---
description: Build the bootstrap endpoint — per-user MCP servers, skills, dynamic config
---

# Bootstrap endpoint

You host an HTTPS GET handler. The add-in calls it at startup with the user's
Entra token, you return per-user JSON, the response overrides manifest and
extension attrs for that user. This is how you push structured config —
`mcp_servers`, `skills` — that flat string attrs can't carry.

## Ask first

Figure out which mode you're in before walking the spec:

- **Just want to understand it?** Answer from the sections below. Common
  questions: what's the response shape, how does `{{...}}` work, why is CORS
  biting me.
- **Building one?** Ask: new handler or editing an existing one? Lambda,
  Cloud Function, Express, Python, something else? Then jump to
  [Scaffolding](#scaffolding-a-handler) — the sections in between are the
  contract you're coding against.

## This vs extension attrs

Both deliver per-user config. Pick by what you're carrying.

| | [Extension attrs](update-user-attrs.md) | Bootstrap endpoint |
|---|---|---|
| You write | `az rest PATCH` per user | An HTTPS service |
| Carries | On Anthropic's app, only the eight keys listed there; flat strings, ≤256 chars | Any JSON — arrays, nested, base64 |
| Good for | Token rotation, region override | `mcp_servers`, `skills`, anything structured |
| Refresh | Token cache, ~1hr lag | `bootstrap_expires_at`, you control it |
| Auth | Entra token claims (passive) | You validate the JWT (active) |

If you only need to swap `gateway_token` per user, attrs are less work. The
moment you want a Linear MCP server for one team and a Jira one for another,
you're here.

## Template interpolation

`{{key}}` templates expand in one place only: the `url` and `headers` values
of an `mcp_servers` entry. The add-in substitutes against the **merged config
chain** — manifest params, then extension attrs, then this response, each layer
overriding the last. You don't echo a value back just so a template can see it;
if `gateway_token` is already in the manifest or an attr, or elsewhere in this
response, `{{gateway_token}}` resolves.

Every other value, `bootstrap_url` included, is used exactly as written, so a
`{{...}}` there stays literal. Tell users apart by the Entra token your endpoint
validates, not by a templated URL.

A `{{key}}` with no value (a typo, or a key never set anywhere) makes the add-in
skip that connector without showing an error, so if a connector is missing,
check its templates first.

## CORS — every URL needs it

The add-in is a browser. Every fetch — `bootstrap_url`, every
`mcp_servers[].url`, every `skills[].url` — happens browser-side from inside
the Office taskpane. Without `Access-Control-Allow-Origin:
https://pivot.claude.ai` on the response, the browser blocks it before the
add-in sees a byte. The server returns 200, the add-in gets nothing, and
nothing in the add-in's logs tells you why. This is the most common "it's not
working" cause.

| URL | Where CORS lives |
|---|---|
| `bootstrap_url` | Your handler's response headers. Behind API Gateway / Cloud Functions, also configure the `OPTIONS` preflight — the browser sends one before any request with custom headers. See the recommended preflight response below. |
| `mcp_servers[].url` | The MCP server itself. Public ones (Linear, Atlassian) already allow it. Internal ones almost certainly don't until you add it. |
| `skills[].url` | **The bucket, not the URL.** Presigned URLs auth the request — they don't grant CORS. S3 needs a bucket CORS config, GCS needs `gsutil cors set`, Azure needs blob service CORS rules. |
| `otlp_endpoint` | Your OTEL collector's HTTP receiver. Most collectors default to same-origin only — set `cors.allowed_origins` on the OTLP/HTTP receiver. |

For `bootstrap_url`, the recommended preflight response is:

```
Access-Control-Allow-Origin:  https://pivot.claude.ai
Access-Control-Allow-Methods: GET
Access-Control-Allow-Headers: Authorization, X-Claude-User-Agent, *
```

Allowing `*` for request headers is safe here — security comes from the Entra
token, not header filtering — and keeps preflights working if the add-in adds
headers in future. Keep `Allow-Origin` pinned to `https://pivot.claude.ai`.

The presigned-URL one bites hardest because `curl` works (curl ignores CORS),
the signature is valid, the object exists, and the skill still doesn't load.
Set bucket CORS once:

```json
// S3 — aws s3api put-bucket-cors --bucket <name> --cors-configuration file://cors.json
{ "CORSRules": [{ "AllowedOrigins": ["https://pivot.claude.ai"], "AllowedMethods": ["GET"], "AllowedHeaders": ["*"] }] }
```

```bash
# GCS — gsutil cors set cors.json gs://<bucket>
[{"origin": ["https://pivot.claude.ai"], "method": ["GET"], "responseHeader": ["*"]}]
```

```bash
# Azure — az storage cors add --services b --methods GET --origins https://pivot.claude.ai --allowed-headers '*' --account-name <name>
```

If you're debugging a CORS failure: open the browser devtools inside the
taskpane (right-click → Inspect on Windows, or attach via Safari's Develop
menu on Mac), look for the request in the Network tab. A CORS block shows as
a failed request with no response body and a console error naming the origin.

## Request

```
GET <bootstrap_url>                            # exactly as configured
Authorization: Bearer <entra_token>            # only if entra_sso=1 in manifest
X-Claude-User-Agent: claude-<app>/<version>    # always sent
```

`X-Claude-User-Agent` identifies which Office host the add-in is running in.
`<app>` is one of `word`, `excel`, or `powerpoint`; `<version>` is the add-in
build (e.g. `claude-excel/1.4.2`). Use it to return different skills or MCP
servers per Office product, or to gate the add-in to specific hosts for a user.

Without `entra_sso=1` there's no Authorization header — the request is
anonymous from the add-in's side. That's fine if the endpoint sits behind
network isolation, mTLS, or another auth layer the add-in doesn't see.

With `entra_sso=1`, validate the JWT before trusting it:

| Claim | Check |
|---|---|
| `aud` | `c2995f31-11e7-4882-b7a7-ef9def0a0266` — the add-in's default app ID, or your own app's GUID if you set `graph_client_id` in the [manifest](manifest.md#entra-sso). Anything else means the token wasn't minted for this. |
| `iss` | `https://login.microsoftonline.com/<YOUR_TENANT_ID>/v2.0` — your tenant. Reject other tenants. |
| `exp` | Not expired. Libraries handle this; don't hand-roll it. |
| `oid` | The user's stable object ID. This is your lookup key — email (`upn`/`preferred_username`) can change, `oid` doesn't. |

If you set `entra_scope` in the [manifest](manifest.md#entra-sso), the Bearer
is an **access token**, not an ID token. Validate `aud` = your API's
Application ID URI (`api://<guid>`, not the client GUID) and check `scp`
contains the scope(s) you defined — `scp` is a space-delimited list when
`entra_scope` names more than one. `iss`, `exp`, `oid`, and signature
verification are the same.

Signature verification needs Microsoft's JWKS
(`https://login.microsoftonline.com/<TENANT_ID>/discovery/v2.0/keys`). Use a
library — `jose` (Node), `PyJWT` + `cryptography` (Python), `Microsoft.IdentityModel.Tokens`
(.NET). Hand-rolled JWT verification is where security bugs live.

## Response

`200 OK`, `Content-Type: application/json`, CORS header per
[above](#cors--every-url-needs-it).

The body is a flat object. Every field is optional — return only what differs
for this user. Unknown keys are ignored, so you can add fields the current
add-in version doesn't read yet and they'll light up when it ships.

### Provider keys

Any of the cloud config keys from the [manifest](manifest.md#keys-by-cloud)
table — `gateway_url`, `gateway_token`, `aws_role_arn`, `gcp_region`, etc.
Same names, same meanings, just per-user.

If you return `gateway_api_format: "vertex"`, also return `gcp_project_id` and
`gcp_region` (or set them at a lower layer) — they're path segments in the
Vertex `:rawPredict` URL the add-in constructs. `"bedrock"` needs no extras.

### Telemetry

```json
"otlp_endpoint": "https://otel-collector.your-domain.com",
"otlp_headers": "Authorization=Bearer <collector-token>",
"otlp_resource_attributes": "team.name=platform,deployment.environment=prod"
```

`otlp_endpoint` is the base HTTPS URL of an OpenTelemetry collector you
operate; the add-in appends `/v1/traces` and posts OTLP/HTTP. `otlp_headers`
uses the standard `key1=value1,key2=value2` format.
`otlp_resource_attributes` uses the same format (matching the
standard `OTEL_RESOURCE_ATTRIBUTES` variable) and is merged into the
OpenTelemetry Resource on every span — use it when your collector requires
specific resource attributes for routing or attribution. The collector must
allow CORS from the add-in origin — see [above](#cors--every-url-needs-it).

### `inference_headers`

```json
"inference_headers": { "x-application-id": "app123" }
```

Extra HTTP headers attached to every request the add-in sends to your gateway
(`gateway_url`) — typically accounting tags the gateway uses for cost
allocation. Applies only to gateway deployments; direct cloud connections
ignore it. The add-in treats them as opaque pass-through; `Authorization`,
`x-api-key`,
`Content-Type`, `Host`, `Content-Length`, `User-Agent`, `Cookie`, and any
`anthropic-*` / `x-amz-*` / `x-goog-*` header are reserved and dropped.

### `mcp_servers`

Array of MCP servers the add-in connects to for this user.

```json
"mcp_servers": [
  { "url": "https://mcp.linear.app/sse", "label": "Linear" },
  {
    "url": "https://internal.yourcompany.com/mcp/risk",
    "label": "Risk Dashboard",
    "headers": { "Authorization": "Bearer {{gateway_token}}" }
  }
]
```

| Field | |
|---|---|
| `url` | MCP server endpoint. Interpolated. |
| `label` | Display name in the add-in UI. |
| `headers` | Optional. Sent on every request to that server. Values interpolated — this is how you thread a per-user token through without the endpoint ever seeing it. |

### `skills`

Array of skills loaded for this user. Each is either inlined as base64 or
fetched from a URL — set one or the other.

```json
"skills": [
  {
    "name": "deal-memo",
    "description": "Draft a deal memo from a term sheet",
    "url": "https://yourbucket.s3.amazonaws.com/skills/deal-memo.zip?X-Amz-..."
  },
  {
    "name": "compliance-check",
    "content": "IyBDb21wbGlhbmNlIGNoZWNrCgpSZXZpZXcgdGhlIGRvY3VtZW50IGZvci4uLg=="
  }
]
```

| Field | |
|---|---|
| `name` | Skill identifier. |
| `description` | Optional. Shown in the skill picker. |
| `content` | Base64 bytes. Either a zip (full skill bundle with `SKILL.md` + assets) or the raw `SKILL.md` text — the add-in sniffs which on decode. |
| `url` | Presigned URL (S3, GCS, Azure SAS). Bare GET, no auth headers added — bake auth into the signature. Response body sniffed the same way as `content`. |

Inline `content` is simplest for small text-only skills. Use `url` once
you're shipping zips with images or the base64 starts bloating the response.

### `disabled_features`

JSON array of feature slugs to lock for this user. Same vocabulary as the
[manifest key](manifest.md#disabled-features) — bootstrap is the per-user
layer. It replaces the manifest's list for that user rather than adding to it,
so repeat any org-wide slugs.

```json
"disabled_features": ["skills.authoring"]
```

### `available_models`

Model-picker override for this user — same semantics and entry forms as the
[manifest key](manifest.md#available_models). A JSON array of ids and/or
`{id, label}` objects; because it is an override, list every model the user
should keep.

```json
"available_models": [{ "id": "claude-opus-4-8", "label": "Opus 4.8" }, "claude-sonnet-5"]
```

### `access_policies`

Native JSON array of allow/deny statements — the per-user layer of the
[manifest key](manifest.md#access_policies); build the array with
[access-policies](access-policies.md). It replaces the manifest's array for
that user rather than adding to it, so repeat any org-wide statements. Pass it
as a real array, not a string:

```json
"access_policies": [
  { "effect": "deny", "action": "addin.access",
    "resource": { "type": "open_file",
      "identifiers": [{ "type": "mip_label_guid", "equals": "<guid>" }] } }
]
```

### `bootstrap_expires_at`

Epoch timestamp (seconds or milliseconds — auto-detected) for when this
config goes stale. The add-in re-fetches before expiry. Omit and the config
lives until the taskpane reloads.

Set this when you're vending short-lived tokens. Don't set it as a
keepalive — if nothing in the response expires, the refetch is wasted.

## Scaffolding a handler

A runnable Python/FastAPI reference with RBAC for `skills` and `mcp_servers`
lives at [`examples/python-bootstrap/`](../examples/python-bootstrap/) — point
them there if they want something to copy.

When they want one built, write it for them. The contract above is what
you're coding against. Get these right:

**JWT validation is the security boundary.** Verify signature against
Microsoft's JWKS, check `aud` and `iss` exactly, pull `oid` for the user
lookup. A handler that skips this and trusts `preferred_username` from an
unverified token is an open endpoint with extra steps.

**CORS on every URL you return,** not just the handler — see the
[CORS section](#cors--every-url-needs-it). Easy to ship a working handler that
returns presigned skill URLs from a bucket with no CORS config, and the skills
never load.

**User lookup is their business logic.** Leave a clear `// TODO: look up
config for oid` where the real work goes — DynamoDB, Postgres, a YAML file,
whatever they have. Don't guess; ask what their source of truth is.

**Return sparse.** Only the keys that differ from manifest defaults. An empty
`{}` is a valid response — means "this user gets the org-wide config."

Ask before writing: Lambda + API Gateway, Cloud Function, plain Express,
something else? And where does per-user config live — inline in the handler
(fine for a pilot), or read from a store?
