---
description: Diagnose deployment issues (stale config, connect failures, missing add-in)
---

# Debug a Claude Office deployment

You are helping an enterprise admin diagnose why the deployed add-in isn't
working right. Start by asking **what's wrong**, then route.

## Triage

Ask the admin to describe the symptom. Route by answer:

| Symptom | Section |
|---|---|
| Updated the manifest but users still see old config | [Stale config after update](#stale-config-after-update) |
| Add-in shows "Connection failed" | [Read the error paste](#read-the-error-paste) |
| Add-in doesn't appear in Excel/PowerPoint at all | [Add-in not visible](#add-in-not-visible) |
| Want to test/iterate a manifest locally before deploying | [Sideload a manifest for local debugging](#sideload-a-manifest-for-local-debugging) |
| Sign-in popup fails or loops | [Admin consent](#admin-consent) |
| Need to see the browser console | [Opening browser devtools](#opening-browser-devtools-on-the-add-in) |

If they have an error paste from the add-in (the **Copy error details** button
on the connect-failed screen), always start there. It carries everything.

---

## Read the error paste

Paste structure:

```
Claude for Office connection failed (<Provider>)
Build: <sha>

<friendly message>

Request:
  <key>: <value actually sent>
  ...

Manifest params:
  <key>: <value the deployed manifest carries>
  ...

Raw error:
<SDK/HTTP error>
```

**What to check:**

- `Request:` vs `Manifest params:` delta. Keys are the same snake_case names
  in both blocks, so diff directly. If they differ, the user typed override
  values into the form. If they match, the manifest values went through
  unchanged.
- `Manifest params:` `m` key is the version tag (e.g. `unified-1.0.0.11`). If
  it's below what you last uploaded, the user is on a stale manifest. Go to
  [Stale config](#stale-config-after-update).
- `Raw error:` is the ground truth. Common patterns:
  - `invalid_client` (401, Google) → wrong `google_client_secret` for that
    `google_client_id`. Verify in GCP Console → Credentials.
  - `Load failed (<host>)` → network blocked at the WebView layer. Firewall
    needs to allow that host.
  - `STS AssumeRoleWithWebIdentity failed` → AWS IAM OIDC provider
    misconfigured or role trust policy wrong.
  - `HTTP 401/403` (gateway) → bad token or gateway rejected the key.

---

## Stale config after update

Two caches, two clocks:

| Layer | Who holds it | TTL | How to clear |
|---|---|---|---|
| Service | M365 Admin Center → Exchange Online → client | Up to **72h** for updates (24h for fresh deploys) | Wait, or redeploy with a fresh `<Id>` |
| Client | Office app's Wef folder on each machine | Until app restart, sometimes longer | Clear the cached manifests (see below) |

Microsoft's own FAQ:
> It can take up to 72 hours for add-in updates, changes from turn on or turn off to reflect for users.
> https://learn.microsoft.com/en-us/microsoft-365/admin/manage/centralized-deployment-faq

### Confirm what Admin Center is serving

Admin Center silently ignores re-uploads with the same `<Version>`. If you
uploaded a fix without bumping the fourth segment, it never took. Open M365
Admin Center → Integrated apps → your add-in → check the listed version.

### Force a client-side refresh

A stale **sideloaded** manifest is stored differently per platform:

- **macOS** — a file `<addin-id>.manifest-*.xml` in each app's
  `Documents/wef` folder, alongside every other add-in.
- **Windows** — a **registry** value under
  `HKCU:\SOFTWARE\Microsoft\Office\16.0\Wef\Developer` (there is no
  per-add-in file to delete; clearing the `Wef` *folder* is a different,
  blunter operation — see the caveat below).

Use the helper scripts. They target **only** your add-in's `<Id>` and do
direct `rm`/registry edits — they do **not** shell out to
`office-addin-dev-settings` (its removal path has burned us on customer
calls):

- macOS: [`scripts/clear-addin-cache.sh`](../scripts/clear-addin-cache.sh)
- Windows: [`scripts/clear-addin-cache.ps1`](../scripts/clear-addin-cache.ps1)

Quit Excel/Word/PowerPoint first. The scripts are **ID-first** — pass the
add-in `<Id>` directly (handy when iterating across new/multiple IDs); the
manifest path is an optional convenience that just reads `<Id>` for you.

```bash
# macOS — list everything, do nothing:
./scripts/clear-addin-cache.sh

# Dry-run by ID (preferred), or via the manifest:
./scripts/clear-addin-cache.sh --id <GUID>
./scripts/clear-addin-cache.sh ~/path/to/manifest.xml

# Actually remove (only this ID's files):
./scripts/clear-addin-cache.sh --id <GUID> --apply
```

```powershell
# Windows — same flow, registry-scoped:
.\scripts\clear-addin-cache.ps1                  # list, do nothing
.\scripts\clear-addin-cache.ps1 -Id <GUID>       # dry-run
.\scripts\clear-addin-cache.ps1 -Id <GUID> -Apply
```

Both **dry-run by default** — nothing is removed without `--apply` /
`-Apply`. No-args lists every registered add-in so you confirm the ID
first. Other add-ins are never affected.

If the ID matches nothing the script says **NOT cleared** and exits non-zero
— that means a typo or an already-removed add-in, *not* success. Re-run with
no arguments and copy the ID from the list. Don't escalate to a folder-wide
wipe on the strength of a miss here.

**Neither script can touch the user's data.** Chat history, skills, MCP
registrations, and memory are stored by the WebView, keyed by the origin the
add-in is served from — not by add-in ID. On macOS that's a different subtree
from the manifests (`Data/Library/WebKit/WebsiteData` vs `Data/Documents/wef`);
on Windows the clear script only ever writes to `HKCU`, never to disk. Clearing
the manifest by ID is safe to do on a machine whose history matters.

**You must fully restart the Office app after clearing.** Removing the
file/registry entry does nothing until the app re-reads it on launch — and
a *backgrounded* app counts as still running. Quit **and reopen** Excel /
Word / PowerPoint, confirming no lingering process first:
`pkill -f "Microsoft Excel"` (macOS) / check Task Manager (Windows). The
script also prints this reminder when it finishes.

**Deleting local/sideloaded manifests by ID is safe and works.** In
practice, removing just the one add-in's file (macOS) or registry value
(Windows) cleanly drops that add-in and leaves the rest loading normally —
we do this routinely. Microsoft's "don't delete individual files" warning
is about a *different* cache (below), not these local dev/sideload entries;
don't let it scare you off the surgical path here.

> **Centrally-deployed (Admin Center) staleness on Windows** is a
> *different* cache: `%LOCALAPPDATA%\Microsoft\Office\16.0\Wef\<guid>\…`,
> stored under opaque hashes, **not** by add-in ID. Microsoft's official
> guidance is conservative — clear that folder's contents as a whole
> because *"deleting individual manifest files can cause all add-ins to
> stop loading."* In practice targeted deletion there can work too, but
> the filenames aren't ID-mapped so it's hard to be surgical — which is
> why these scripts deliberately do **not** touch it. If a
> centrally-deployed update is
> stale, prefer waiting out the service TTL or redeploying with a fresh
> `<Id>` (below) over hand-deleting that cache.
>
> ⚠️ **On Windows that wipe is destructive.** The add-in's chat history,
> skills, MCP registrations, and memory live *inside* the same tree
> (`%LOCALAPPDATA%\Microsoft\Office\16.0\Wef\webview2\…`), and Anthropic
> cannot restore them. The widely circulated "just delete the `Wef` folder"
> fix deletes the user's conversations along with the manifest cache. If
> anyone is about to do it, run
> [`:export-data`](export-data.md) first.

If it's still stale after the restart, the service-side cache hasn't caught
up. Wait, or use a fresh `<Id>` (below).

Microsoft's cache-clear doc: https://learn.microsoft.com/en-us/office/dev/add-ins/testing/clear-cache

### Nuclear option: redeploy with a fresh Id

If 72h is unacceptable, a fresh `<Id>` UUID forces Admin Center and every
client to treat it as a brand-new add-in (24h fresh-deploy SLA, usually much
faster). Edit `manifest.xml`, replace the text inside `<Id>` with a new UUID
(`uuidgen` on mac/linux, `[guid]::NewGuid()` in PowerShell), re-upload.

---

## Add-in not visible

- **Not in the ribbon:** Check M365 Admin Center → Integrated apps → your
  add-in → Users tab. Is the user (or their group) assigned? Nested groups
  aren't supported.
- **Shows "My Add-ins" but not the ribbon button:** The manifest's `<Hosts>`
  may not include this app. Check both `<Hosts>` lists (top-level and under
  `<VersionOverrides>`).
- **Fresh deploy, been <24h:** Normal. Microsoft's SLA is 24h for first-time
  deployment visibility.

---

## Sideload a manifest for local debugging

For iterating on a manifest **without going through Admin Center deployment**
(no 24–72h cache wait), point Office at a local manifest file directly. The
manifest stays wherever it is on disk; you just tell Office where to find it.
Pick the recipe for the customer's OS.

Use the helper scripts — they read the `<Id>` from the manifest and
install it the right way per platform (macOS: a `<Id>.manifest.xml` file in
each app's `Documents/wef`; Windows: a registry value under
`HKCU:\SOFTWARE\Microsoft\Office\16.0\Wef\Developer` named by the `<Id>`).
Both do direct file/registry writes — **not** `office-addin-dev-settings`.

- macOS install: [`scripts/sideload-addin.sh`](../scripts/sideload-addin.sh)
- Windows install: [`scripts/sideload-addin.ps1`](../scripts/sideload-addin.ps1)
- Remove (either OS): `clear-addin-cache.{sh,ps1}` — see
  [Force a client-side refresh](#force-a-client-side-refresh)

```bash
# macOS — installs directly:
./scripts/sideload-addin.sh ~/path/to/manifest.xml
```

```powershell
# Windows — installs directly:
.\scripts\sideload-addin.ps1 C:\path\to\manifest.xml
```

Sideloading is additive and idempotent, so it installs directly — **no
dry-run** (unlike the destructive `clear-addin-cache`, which stays dry-run
by default). The install names the entry by the add-in `<Id>`, so removal
later is the exact inverse: `clear-addin-cache.{sh,ps1} --id <GUID>
--apply` (the sideload script prints the precise remove command on
completion).

Then **fully quit and reopen** Excel / Word / PowerPoint — check Task
Manager (Windows) / `pkill -f "Microsoft Excel"` (macOS) first; a
backgrounded app won't re-read the registry or rescan the folder. The
add-in appears under **Insert → My Add-ins** (Windows also shows it on the
**Home** tab / **Shared Folder** group); pin it.

**Notes (both platforms):**
- This is per-user and per-machine — it doesn't touch tenant deployment. It's
  purely for the customer to debug/iterate on their own box.
- A locally sideloaded manifest **wins over** a centrally deployed one with
  the same `<Id>`, so this is also a fast way to test a manifest fix before
  re-uploading to Admin Center.
- Pair this with [browser devtools](#opening-browser-devtools-on-the-add-in)
  to see console/network while iterating.
- If a stale copy keeps loading, also clear the cache — see
  [Force a client-side refresh](#force-a-client-side-refresh).

Microsoft's sideloading references:
- Windows: https://learn.microsoft.com/en-us/office/dev/add-ins/testing/create-a-network-shared-folder-catalog-for-task-pane-and-content-add-ins
- macOS: https://learn.microsoft.com/en-us/office/dev/add-ins/testing/sideload-an-office-add-in-on-mac

---

## Admin consent

If the user sees a sign-in popup that closes immediately or loops, the tenant
hasn't granted admin consent to the Claude app. Run
[`:consent`](consent.md) to generate the consent URL for a Global Admin to
approve. The symptom in error pastes: `user_canceled` in the raw error (the
broker maps any unclassifiable close to that).

---

## Silent SSO / Entra token failures

- **`AADSTS50194: …not configured as a multi-tenant application` /
  `Use a tenant-specific endpoint`** — your `graph_client_id` (or the
  `entra_scope` resource app) is a single-tenant app, and the add-in build is
  old enough to still request tokens against the `/common` authority. Newer
  builds resolve a tenant-specific authority automatically when
  `graph_client_id` is set. Fix: have users update to the latest add-in
  version. There is no manifest workaround on an old build.
- **`entra_scope requires graph_client_id`** — `entra_scope` was set without
  `graph_client_id`. Custom-scope access tokens must be issued by your own
  Entra app, not the default; set both. The build script also rejects this
  pairing.
- **Silent SSO fails, then an interactive popup works** — expected on first
  run before a service principal exists in the tenant. Once admin consent is
  granted (see above) the silent path succeeds.

---

## Opening browser devtools on the add-in

When you need the WebView's console — JS errors, network tab, the add-in's
debug logs — you have to attach the host OS's browser devtools. The add-in runs
in an embedded WebView with no address bar and no built-in F12, so each OS
has its own recipe.

### macOS (Safari Web Inspector)

Three gates. **Gate 3 is the one everyone misses.**

1. **Office developer extras** — quit the app first, then:
   ```bash
   defaults write com.microsoft.Excel OfficeWebAddinDeveloperExtras -bool true
   defaults write com.microsoft.Powerpoint OfficeWebAddinDeveloperExtras -bool true
   defaults write com.microsoft.Word OfficeWebAddinDeveloperExtras -bool true
   ```
   Makes right-click → **Inspect Element** appear inside the task pane.

2. **Safari Develop menu** — Safari → Settings → Advanced → check *Show
   features for web developers*.

3. **macOS Developer Tools allowlist** (Sonoma and later) — System Settings
   → Privacy & Security → Developer Tools → toggle **Terminal** on. Without
   this, Safari's Develop menu shows *"No Inspectable Applications"* even
   with gates 1 and 2 open.

With the task pane open, either right-click inside it → **Inspect Element**,
or go to Safari → Develop → *[your machine name]* → find the add-in host
(`pivot.claude.ai` in prod, your configured domain otherwise).

**Gotchas:**
- **Office updates silently reset gate 1.** If inspection worked last week
  and doesn't now, re-run the `defaults write`.
- *"No Inspectable Applications"* = gate 3 missing, or the Office app wasn't
  fully quit before `defaults write`. `pkill -f "Microsoft Excel"` then
  relaunch.
- The task pane has to be **open** (not just the app) for it to appear under
  Safari's Develop menu.

### Windows (Edge DevTools)

Depends on which WebView engine Office is using. Current M365 on Win10/11
with the WebView2 runtime gets Chromium; older perpetual Office or machines
without the runtime may still be on IE11/Trident.

**WebView2 (Chromium — the common case):**

Right-click inside the task pane → **Inspect**. That's it, no gates. If
right-click doesn't show Inspect, install **Microsoft Edge DevTools
Preview** from the Microsoft Store — it lists all attachable WebView2
targets including Office add-ins. Launch it, find the add-in's URL in the
target list, click to attach.

**IE11/Trident (legacy Office 2019/2021 perpetual):**

Run the IEChooser from an admin PowerShell:
```powershell
& "C:\Windows\SysWOW64\F12\IEChooser.exe"
```
Pick the add-in's page from the list. If the list is empty, the task pane
isn't open yet — open it first, then refresh IEChooser.

Microsoft's walkthrough: https://learn.microsoft.com/en-us/office/dev/add-ins/testing/debug-add-ins-using-devtools-edge-chromium
