---
description: Export a copy of a user's add-in chat history, skills, MCP registrations, and settings before a machine is rebuilt
---

# Export add-in data

Chat history, uploaded skills, MCP registrations, memory, and settings live in browser
storage **on the user's own machine**. Anthropic does not back up this data and
cannot restore it into the add-in. These scripts make a copy of it.

| Platform | Script |
|---|---|
| macOS | `scripts/export-addin-data.sh` |
| Windows | `scripts/export-addin-data.ps1` |

**Read only.** They read Office's storage and write only to the folder you
name. They never modify, move, or delete anything in Office. Run with no
arguments and they just print what they found.

```bash
./scripts/export-addin-data.sh                      # macOS: list
(umask 077; ./scripts/export-addin-data.sh --out ~/claude-export)
```
```powershell
.\scripts\export-addin-data.ps1                     # Windows: list
.\scripts\export-addin-data.ps1 -Out "$env:USERPROFILE\claude-export"
```

## Why reinstalling the add-in doesn't lose anything

The manifest is a **pointer, not a container**. It holds an `<Id>`, a
`<Version>`, and a `<SourceLocation>` URL — and no data. Office reads it,
then opens that URL in an embedded browser (WKWebView on macOS, WebView2 on
Windows). From there the ordinary web rules apply: that browser gives
IndexedDB to the page's **origin** — `scheme://host:port` — exactly as Chrome
or Safari would.

So the ID and the storage live on two different keys:

```
  manifest.xml                       the WebView                storage bucket
  ┌──────────────────────┐           ┌───────────────┐          ┌─────────────┐
  │ <Id>  3499c065-…     │──ignored─╳│               │          │             │
  │ <Version> 1.0.0.11   │──ignored─╳│  loads  URL   │──origin─▶│ IndexedDB   │
  │ <SourceLocation>     │──────────▶│               │          │  for that   │
  │   https://host/…     │           └───────────────┘          │   origin    │
  └──────────────────────┘                                      └─────────────┘
         ▲                                                             ▲
         │ replaced / deleted / re-ID'd / version-bumped               │
         └──── none of this reaches ───────────────────────────────────┘
```

Deleting a manifest is like deleting a bookmark: the site's cookies don't go
with it. Put a new manifest in place pointing at the same URL and the same
bucket is waiting — the ID it carries is irrelevant to the lookup.

You can see this directly: a pilot manifest and a production manifest with
**different `<Id>`s** that both point at `https://pivot.claude.ai` share one
store, because the origin is the same. The add-in ID appears nowhere in the
storage path.

So all of these keep the history in place, with nothing to do:

- replacing the manifest with a new one
- deleting the manifest, or uninstalling and reinstalling
- moving between a sideloaded manifest and the store listing
- a version bump, or a fresh `<Id>` to dodge the Admin Center cache

What **does** move the data is a change to the origin or to the profile
holding it:

| Change | Effect |
|---|---|
| Add-in served from a new host, or `https`→`http`, or a different port | New origin → new empty bucket. The old one still exists but nothing reads it. |
| Machine rebuilt, or the browser profile wiped | Gone. Anthropic cannot restore it. |
| Windows: Office signed into a different account | Different profile path → different bucket. Reversible — sign back in. |

## When you need this

Export when the machine or the storage location is about to change:

| Situation | Why |
|---|---|
| A PC or Mac is being rebuilt, reimaged, or handed to someone else | Anthropic cannot restore this data. |
| Clearing the Office add-in cache on **Windows** | The add-in's storage lives inside the `Wef` folder, so "delete the Wef folder" removes chat history too. On macOS these are separate trees and clearing the cache is harmless. |
| Roaming-profile / FSLogix cleanup, or Edge policies like `ClearBrowsingDataOnExit` | Wipes the browser profile the add-in stores into. |
| Old conversations matter | History keeps the 50 most recent chats per app, and drops the oldest automatically when storage runs low. |

## What is in the export

A plain folder tree, grouped by Office app (macOS) or signed-in account
(Windows), then by website:

```
claude-export/
└── Excel/                            macOS groups by app — each Office app has
    ├── pivot.claude.ai/              its own sandbox, so each keeps separate history
    │   ├── claude-chat-history/
    │   ├── claude-local-skills/
    │   ├── claude-mcp-gateways/
    │   ├── claude-memory/
    │   └── local-storage/            settings, sign-in credentials, onboarding + terms
    └── addins.contoso.com_8443/      a non-default port is kept in the name:
        └── …                         :8443 is a different origin, so a different store
```

Windows groups by signed-in Office account instead of by app, and its
localStorage is one store shared by every origin on that profile, so it is
copied whole and sits beside the origin folders:

```
claude-export\
└── <guid>_ADAL__2\                    the Office account (see "Putting data back")
    ├── pivot.claude.ai\
    │   └── https_pivot.claude.ai_0.indexeddb.leveldb\
    ├── addins.contoso.com_8443\
    └── Local Storage\                 ⚠ whole profile store — ALL origins, not
        └── leveldb\                     just Claude's. Chromium cannot split it.
```

That last folder is the one exception to "only Claude's data". localStorage —
settings, sign-in credentials, the inference config, the onboarding and
terms-accepted flags — is a single LevelDB per profile shared by every origin,
so it cannot be filtered down to one add-in. It is copied whole rather than
dropped, and its size is printed on every run, including the argument-less
preview. If that is unacceptable under your data policy, delete `Local Storage`
from the export; everything else is Claude-only. On macOS localStorage *is*
per-origin, so there it appears as a `local-storage/` folder inside each origin
with nothing extra.

Both layouts are **relabelled for readability, not a path mirror** — the real
locations are nested under salted hashes (macOS) or `…\2\[n]\EBWebView\Default\`
(Windows). Copying the export back over those paths will not work; see
[Putting data back](#putting-data-back).

The export **contains the add-in's sign-in credentials**, because they sit in
the same local storage the scripts copy, and it contains conversation text. It
also holds the connector tokens in the `claude-mcp-gateways` database, which is
its own folder on macOS and sits inside the `.indexeddb.leveldb` folder on
Windows, so deleting the local storage folder from the export does not remove
every credential. On Windows the `Local Storage` folder is the whole profile's
store, so it also holds whatever other add-ins and sites keep there, which can
include their credentials. A rebuilt machine signs in again regardless.

Treat an export folder as a secret. The scripts set no permissions of their
own, so the copy is only as private as the folder you write it to: keep it
somewhere only the people who need it can read, not a shared location (by
default, a folder created directly under `C:\` is readable by every user of
that PC, and a new folder directly in a macOS home folder by every local account
on that Mac, which is why the macOS example runs under `umask 077`; a folder
that already exists keeps the permissions it has). The example paths are inside
the user's profile on that device: before a rebuild, reimage or profile cleanup,
move the export off the device to storage only the people who need it can read,
or it is wiped along with the original.

### Checking an export is complete

On macOS the stores are SQLite, so compare the copy against the original:

```bash
sqlite3 <path>/IndexedDB.sqlite3 'SELECT sum(length(value)) FROM Records;'
```

Matching totals means the copy is whole. Note that `PRAGMA integrity_check`
and `SELECT count(*)` both fail with **`no such collation sequence: IDBKEY`**
— WebKit registers that collation at runtime and the `sqlite3` CLI has no way
to. That error says nothing about the copy; it appears on the *original* file
too. Don't read it as corruption.

## Putting data back

The scripts do not do this, on purpose. Writing into Office's storage risks
damaging a working setup, and the right move depends on why the data went
missing. Keep the export: it is your copy if the data on the device is lost.
Anthropic support cannot restore it into the add-in for you, and there are no
published steps for loading an export back in. If the earlier store is still on
a Windows PC, see
[Restore the earlier store on Windows](https://claude.com/docs/office-agents/data-storage#restore-the-earlier-store-on-windows).

One case worth checking first, because it needs no recovery at all: on
Windows the storage path includes the **signed-in Office account** —

```
%LOCALAPPDATA%\Microsoft\Office\16.0\Wef\webview2\<account>\2\[n]\EBWebView\
```

A GUID ending `_ADAL` is a work or school account; one ending `_LiveId` is a
personal Microsoft account. If Office is signed into a different account than
the one the chats were created under, the add-in reads a different folder and
the history looks gone. **Signing back into the original account brings it
back on its own — no copying needed.** Run the export script with no arguments
to see which account folders exist on the machine; it labels each one.

## Where the data lives

Point a skeptical admin at the folder — it is plain and readable without
running anything. Both scripts print these paths in their `--help` /
`Get-Help` output too.

**Windows** — paste into File Explorer:

```
%LOCALAPPDATA%\Microsoft\Office\16.0\Wef\webview2
```

Then `<account>\2\[n]\EBWebView\Default\IndexedDB\`, where folders are named
after the origin, e.g. `https_pivot.claude.ai_0.indexeddb.leveldb`.

**macOS** — per-app sandbox container, so each app has its own history:

```
~/Library/Containers/com.microsoft.Excel/Data/Library/WebKit/WebsiteData/Default
```

Each subfolder is one origin, named with a salted hash — read the plaintext
`origin` file inside to see which. Chat history is
`IndexedDB/<uppercase SHA-256 of "claude-chat-history">`; check that hash with
`printf 'claude-chat-history' | shasum -a 256`.
