---
description: Generate the add-in manifest XML with your cloud config baked in
---

# Generate add-in manifest

The script fetches the canonical manifest and appends your config to the
taskpane URL. Sensitive settings (`gateway_token`, `azure_api_key`,
`google_client_secret`, `otlp_headers`, `inference_headers`, `mcp_servers`) go
after `#`; other settings are query parameters. Regenerate and redeploy
manifests built with earlier versions. Outlook uses a separate template
because Microsoft's `MailApp` schema is distinct from the `TaskPaneApp` schema
Excel/Word/PowerPoint share, so ask which apps they're deploying and generate
one file per host.

| Host arg | Apps | Template |
|---|---|---|
| `office` | Excel, Word, PowerPoint | `pivot.claude.ai/manifest.xml` |
| `outlook` | Outlook (mail + calendar) | `pivot.claude.ai/manifest-outlook-3p.xml` |

## Keys by cloud

Prompt only for the keys their cloud path needs. Don't ask for all of them.

| Cloud | Keys |
|---|---|
| Vertex | `gcp_project_id` `gcp_region` `google_client_id` `google_client_secret` |
| Bedrock | `aws_role_arn` `aws_region` |
| Foundry | `azure_resource_name` `azure_api_key` — or keyless: `azure_resource_name` + Entra (see [Foundry keyless](#use-the-entra-token-for-foundry-keyless)) |
| Gateway | `gateway_url` `gateway_token` `gateway_auth_header` `gateway_api_format` |
| Gateway (`gateway_api_format=vertex`) | also `gcp_project_id` `gcp_region` |

## Outlook — Microsoft Graph

Outlook reads the user's mailbox and calendar via Microsoft Graph, which
requires a one-time tenant-wide admin consent regardless of which cloud serves
the model. Run [consent](consent.md#outlook--microsoft-graph-consent) before
deploying — otherwise every user hits "Need admin approval" on first open.

If their policy forbids consenting to a third-party app, prompt for
`graph_client_id` (their own single-tenant Entra app's client ID with
Mail.ReadWrite, Calendars.Read, People.Read, User.Read, offline_access
delegated permissions and admin consent granted). Otherwise leave it unset and
the add-in uses Anthropic's multi-tenant app.

## Sovereign / national clouds (GCC-High, DoD, 21Vianet)

The add-in auto-detects the tenant's national cloud at sign-in (from the
authority host Office reports) and resolves the matching Graph + Entra
endpoints, so most sovereign tenants need **no cloud config**. The only
required step is bringing your own Entra app via `graph_client_id` —
Anthropic's multi-tenant app exists only in the commercial cloud; see
[entra-app](entra-app.md#gcc-high--dod--21vianet) for the registration steps in
the Azure Government / 21Vianet portals. A GCC-High Outlook manifest needs
nothing beyond the usual keys:

```bash
node "${CLAUDE_PLUGIN_ROOT}/scripts/build-manifest.mjs" outlook manifest-outlook.xml \
  <provider keys> entra_sso=1 graph_client_id=<your-app-guid>
```

### When to set `graph_cloud`

The cloud is configured as a single enum value — never a URL. Each value maps
to the fixed Graph + Entra endpoint pair from Microsoft's
[national-cloud deployments](https://learn.microsoft.com/graph/deployments)
inside the add-in.

| Tenant | `graph_cloud` | Notes |
|---|---|---|
| Commercial or GCC | `global` | default; may be omitted |
| GCC High | `us-gov-high` | auto-detected; set explicitly to pin it in the reviewed manifest |
| US Gov DoD | `us-gov-dod` | **always required** — DoD shares an authority host with GCC High, so auto-detect picks GCC High |
| China (21Vianet) | `china` | auto-detected; set explicitly to pin it |

A DoD Outlook manifest:

```bash
node "${CLAUDE_PLUGIN_ROOT}/scripts/build-manifest.mjs" outlook manifest-outlook.xml \
  <provider keys> entra_sso=1 graph_client_id=<your-app-guid> graph_cloud=us-gov-dod
```

The build script enforces the same rules the add-in does at load: an
unrecognized value is a hard error, and any non-global `graph_cloud` requires
`graph_client_id` (without one, sign-in fails with an opaque AADSTS700016).

`graph_cloud` also governs the Entra SSO authority for Word/Excel/PowerPoint —
they share the auth path — so include it in the `office` manifest too if you
set it.

**Bedrock / WIF note:** a `.us`-issued idToken has issuer
`https://login.microsoftonline.us/{tenant}/v2.0` — your AWS OIDC identity
provider must be configured with that issuer, not the `.com` one.

## Entra SSO

`entra_sso=1` makes the add-in acquire an Entra ID token at startup. Set it
when your deployment needs the user's Microsoft identity — Bedrock uses it as
the STS web identity, the bootstrap endpoint uses it as Bearer auth, and
per-user attrs ([update-user-attrs](update-user-attrs.md)) ride inside it as
`extn.*` claims.

**Admin consent is a prerequisite.** Without it, every user hits a Microsoft
consent dialog on first open. Run [consent](consent.md) first so
`entra_sso=1` is silent for your users.

If you don't need Entra — static gateway config, Vertex with Google OAuth —
leave it off. Users won't see a Microsoft prompt for a setup that doesn't
involve Microsoft.

**Bring your own Entra app.** By default the token is requested as Anthropic's
multi-tenant app (`c2995f31-…`), so its `aud` claim is that GUID. If your
bootstrap endpoint or token-exchange service requires `aud` to match an app
registered in *your* tenant, set `graph_client_id=<your-app-guid>`. See
[entra-app](entra-app.md) for the registration steps (redirect URIs, API setup,
admin consent). [consent](consent.md) covers Anthropic's default app only.

**Send an access token instead of the ID token.** With `graph_client_id` alone
the add-in still sends an *ID token* to your bootstrap endpoint — `aud` is your
app's GUID, but there's no `scp` claim. If your endpoint is a standard OAuth2
protected resource that validates `aud` + `scp`, or an RFC 8693 token-exchange
service, set `entra_scope=api://<your-app-guid>/<scope>` and the add-in
requests an *access token* for that scope instead. The Bearer it sends carries
`aud` = your API's App ID URI and `scp` = the granted scope. In Entra, on your
app registration: **Expose an API** (Application ID URI `api://<guid>`), add a
scope such as `access_as_user`, and grant the same app delegated permission to
it, then grant admin consent for the tenant. In the app manifest, set
`accessTokenAcceptedVersion: 2` so the issued token uses v2.0 claims
(`iss = login.microsoftonline.com/<tid>/v2.0`, `azp`, `preferred_username`);
leave it unset and you get v1.0 tokens, which your validator may reject.
`/.default` (requests all consented scopes) also works.

**Multiple scopes.** `entra_scope` accepts a comma- or whitespace-separated
list — `entra_scope=api://<guid>/use_llm,api://<guid>/admin`. All scopes must
target the **same resource**: one access token has one `aud`, so MSAL cannot
mint a token spanning two APIs (`api://torii/x,api://other/y` will fail or
silently honor only one). The Bearer's `scp` claim is the space-joined list.
If you need every consented scope, prefer `/.default` over enumerating them.

`entra_scope` requires `graph_client_id` — the build script enforces *that
pairing* but not the scope string itself: any non-blank value is accepted and
Entra validates the syntax at sign-in (a malformed scope surfaces as an
`AADSTS` error, not a build failure). Both keys are manifest-only: the add-in
needs them to initialize NAA *before* it can read extension attrs or call your
bootstrap endpoint, so neither can arrive through those layers. Leave
`entra_scope` unset and the ID token is sent.

## Use the Entra token as your gateway credential

If your gateway already validates Entra JWTs (`aud` + `scp` against your own
API resource), you don't need a separate `gateway_token` or a bootstrap hop —
set `gateway_auth_source=entra` and the add-in sends the Entra access token it
acquired above directly as `Authorization: Bearer` on every gateway call, and
silently re-acquires it before expiry. The end-user experience is zero-input
SSO: open the add-in, start chatting.

```bash
node "${CLAUDE_PLUGIN_ROOT}/scripts/build-manifest.mjs" office manifest.xml \
  gateway_url=https://llm-gateway.your-org.example \
  entra_sso=1 \
  graph_client_id=<client-app-guid> \
  entra_scope=api://<resource-app-guid>/access_as_user \
  gateway_auth_source=entra
```

`gateway_auth_source=entra` requires `entra_scope` (and therefore
`graph_client_id` and `entra_sso=1`); the build script enforces this. It
implies `gateway_auth_header=authorization`, so you can omit that key. Don't
also set `gateway_token` — it's ignored, and the script warns.

## Use the Entra token for Foundry (keyless)

Foundry direct normally takes the resource's static `azure_api_key`. To drop the
key and have each user authenticate with their own Entra identity, set
`gateway_auth_source=entra` alongside `azure_resource_name` and leave
`azure_api_key` out. The scope targets Azure's Cognitive Services resource, not
an API you expose:

```bash
node "${CLAUDE_PLUGIN_ROOT}/scripts/build-manifest.mjs" office manifest.xml \
  azure_resource_name=<your-foundry-resource> \
  entra_sso=1 \
  graph_client_id=<your-app-guid> \
  entra_scope=https://cognitiveservices.azure.com/.default \
  gateway_auth_source=entra
```

The add-in acquires an access token audienced to `cognitiveservices.azure.com`
and sends it as `Authorization: Bearer` on every Foundry call, re-acquiring it
before expiry. Azure validates the token, then checks that the user holds the
**Cognitive Services User** role on the resource — no key is stored anywhere.
The Entra app needs the Azure Cognitive Services `user_impersonation` delegated
permission (not a self-exposed API); see [entra-app](entra-app.md). If both
`azure_api_key` and `gateway_auth_source=entra` are present, the key is ignored.

**Why `cognitiveservices.azure.com`, not `ai.azure.com`.** The add-in signs each
user in through Nested App Authentication against your Entra app, and that
per-user *delegated* flow pairs with the app's Azure Cognitive Services
`user_impersonation` permission, whose audience is
`https://cognitiveservices.azure.com`. This is the same scope Claude Desktop's
Foundry sign-in uses, so an Entra app already registered for Desktop works
unchanged. Microsoft's SDK and managed-identity docs use `https://ai.azure.com/.default`
instead; a Foundry resource accepts both audiences, but that scope belongs to the
credential-based SDK flow (`DefaultAzureCredential`, `az login`, service
principal), which doesn't use an app-registration delegated permission. For the
add-in's per-user sign-in, use `cognitiveservices.azure.com/.default`.

**Entra setup:** see [entra-app](entra-app.md) — the *Gateway / bootstrap auth*
row of the permissions table, plus the
[backend validation](entra-app.md#what-your-backend-validates) section for the
`iss`/`aud`/`scp`/JWKS values your gateway should check. GCC High / DoD
deployments are covered in the
[same doc](entra-app.md#gcc-high--dod--21vianet).

## Bootstrap endpoint

`bootstrap_url` points to an HTTPS endpoint you host. At startup the add-in
fetches per-user JSON from it — provider keys, `mcp_servers`, `skills` — and
the response overrides manifest values for that user. The add-in fetches the URL
exactly as written.

See [bootstrap](bootstrap.md) for the request/response contract, JWT
validation, and handler scaffolding.

## MCP servers

`mcp_servers` is a JSON array of customer-hosted MCP servers the add-in
connects to directly. Each entry is `{url, label, headers?, discover?}` —
`headers` present means static auth; absent triggers OAuth discovery. `url` and
`headers` values interpolate other config keys via `{{gateway_url}}`-style
templates.

Setting it here applies one list org-wide; per-user lists belong in
[bootstrap](bootstrap.md#mcp_servers), which also has the full schema. The
value is JSON inside a shell arg — single-quote it:

```bash
mcp_servers='[{"url":"{{gateway_url}}/deepwiki/mcp","label":"DeepWiki","headers":{"Authorization":"Bearer {{gateway_token}}"}}]'
```

## Telemetry

`otlp_endpoint` routes the add-in's OpenTelemetry traces to a collector you
operate. Set it to the collector's base HTTPS URL — the add-in appends
`/v1/traces` and posts OTLP/HTTP. gRPC isn't supported (the add-in runs in a
browser WebView). Leave it unset and no custom collector is configured.

`otlp_headers` supplies authentication headers for that collector, in the same
`key1=value1,key2=value2` format as the standard
`OTEL_EXPORTER_OTLP_HEADERS` variable. URL-encode the value in the manifest.

`otlp_resource_attributes` adds attributes to the OpenTelemetry Resource on
every span, in the same `key1=value1,key2=value2` format as the standard
`OTEL_RESOURCE_ATTRIBUTES` variable. Use this when your collector requires
specific resource attributes for routing or attribution (e.g.
`team.name=platform,deployment.environment=prod`). The add-in already sets
`service.name`, `service.version`, and `git.sha`; values you provide here are
merged on top.

Setting these here applies one collector org-wide; per-user routing belongs in
[bootstrap](bootstrap.md#telemetry) — Anthropic's Entra app doesn't carry the
`otlp_*` keys as extension attrs (see [update-user-attrs](update-user-attrs.md)).

## Inference headers

`inference_headers` is a JSON object of extra HTTP headers the add-in attaches
to every request it sends to your gateway (`gateway_url`). Use it for
accounting or cost-allocation tags your gateway expects — e.g., an internal
application ID — so you don't need a header-injecting proxy in front of it.
Applies only when using a gateway; direct cloud connections ignore it.

```bash
inference_headers='{"x-application-id":"app123"}'
```

The add-in treats the values as opaque. `Authorization`, `x-api-key`,
`Content-Type`, `Host`, `Content-Length`, `User-Agent`, `Cookie`, and any
`anthropic-*` / `x-amz-*` / `x-goog-*` header are reserved and silently dropped
— they carry the add-in's own auth and protocol negotiation.

Setting it here applies one header set org-wide; per-user values belong in
[bootstrap](bootstrap.md#inference_headers).

## Auto-connect

Default: when all fields for a provider are set, users skip the connection form
and land straight in chat. Ask: should they instead see the form first
(prefilled, one click)? Yes → `auto_connect=0`.

## Allow Claude.ai sign-in

When any enterprise config key is present, users land on the enterprise
connection screen and the **Back** button to Claude.ai sign-in is hidden
(`allow_1p=0`, the default). Set `allow_1p=1` to keep the **Back** button.

## Disabled features

`disabled_features` is a comma-separated list of feature slugs the admin wants
locked for users. Slugs use `<domain>.<action>` form. Currently enforced:

| Slug | Effect |
|---|---|
| `skills.authoring` | Blocks creating, editing, and uploading skills (create/update tools, `/skillify`, `.skill` upload + drag-drop, skill editing UI). Running admin-provisioned skills is unaffected. |
| `thumbs` | Blocks response feedback (thumbs up / down and the follow-up prompt). |
| `addin.access` | Kill switch — the add-in refuses to run. Almost always wants a document `resource`; use [access-policies](access-policies.md). |
| `file.upload` | Blocks attaching files to the conversation. Same — usually scoped by `resource`. |
| `web_search` | Removes the native web_search and web_fetch server tools (queries otherwise egress to Anthropic's third-party search provider) and the user-facing web-search toggle. Code execution is unaffected. Pair with [`mcp_servers`](#mcp-servers) to substitute your own in-network search tool — with native search disabled, the model uses the tool you attach. |
| `permission_mode.accept_all_edits` | Keeps users in the "Ask before edits" permission mode: "Accept all edits" and "Skip all permissions" can't be turned on, and users already in either are moved back. "Always allow" choices for connectors (MCP servers) are unaffected. |
| `permission_mode.dangerously_always_allow` | Removes the "Dangerously always allow" button from approval cards, so users can't switch to "Skip all permissions". Users already in that mode are moved to "Accept all edits", or to "Ask before edits" if `permission_mode.accept_all_edits` is also listed. |

```bash
disabled_features='skills.authoring'
```

Unknown slugs are ignored (forward-compatible). Setting it here applies one
policy org-wide; per-user policy belongs in [bootstrap](bootstrap.md#disabled_features)
(JSON array) — Anthropic's Entra app doesn't carry `disabled_features` as an
extension attr (see [update-user-attrs](update-user-attrs.md)).

## available_models

`available_models` **overrides** the model picker — when set, users see exactly
the models listed, in the listed order, and nothing else. It replaces the
retired `disabled_models` / `additional_models` pair: because it is an
override, it must include every backend model users should keep, not just
additions or removals.

Two formats:

```bash
# comma-separated ids
available_models='claude-opus-4-8,claude-sonnet-5'

# JSON, when picker labels matter — an array of ids and/or {id, label} objects
available_models='[{"id":"claude-opus-4-8","label":"Opus 4.8"},"claude-sonnet-5"]'
```

Unset (or empty) means the picker is unchanged. Setting it here applies
org-wide; per-user policy belongs in [bootstrap](bootstrap.md#available_models).

## access_policies

`access_policies` is the IAM-shaped successor to `disabled_features` — a JSON
array of allow/deny statements that gates add-in features:

- **No `resource`** — the statement applies everywhere, exactly like a
  `disabled_features` entry (off for everyone).
- **With a `resource`** — the rule is scoped to matching documents, identified
  by Purview sensitivity label or, for the open document, by file path (block
  the add-in entirely on top-secret documents or on a restricted network share,
  or refuse attaching restricted Office/PDF files).

It covers everything `disabled_features` does, plus conditions, allowlists, and
per-statement attribution. Building one usually means fetching label GUIDs
from Purview, so use the guided command:
[access-policies](access-policies.md). Then pass the result as one more key:

```bash
access_policies='[{"effect":"deny","action":"addin.access","resource":{"type":"open_file","identifiers":[{"type":"mip_label_guid","equals":"<guid>"}]}}]'
```

This belongs in the manifest or bootstrap — it is not one of the eight keys
Anthropic's Entra app carries as extension attrs, and more than one statement
soon outgrows an attr's 256-char cap anyway (see
[update-user-attrs](update-user-attrs.md)).

## Version

M365 Admin Center caches by `<Id>` + `<Version>` — re-upload with the same
version is silently ignored. After the script writes `manifest.xml`, ask whether
this replaces an existing deployment; if yes, edit `<Version>` to bump the
fourth segment past their last deployed value. First deploy can leave the
template's version as-is.

## Run

```bash
node "${CLAUDE_PLUGIN_ROOT}/scripts/build-manifest.mjs" office manifest.xml \
  gcp_project_id=<value> \
  gcp_region=<value> \
  auto_connect=0 \
  ...

# and if they're also deploying Outlook:
node "${CLAUDE_PLUGIN_ROOT}/scripts/build-manifest.mjs" outlook manifest-outlook.xml \
  <same provider keys as above> \
  graph_client_id=<value>   # only if NOT using Anthropic's app via the consent URL
```

The script validates key names (unknown keys fail hard) and shape-hints values
(warns but doesn't block — their infra may look different).

## Validate

```bash
npx --yes office-addin-manifest validate manifest.xml
```

If validation passes but M365 Admin Center still rejects or ignores the upload,
match the symptom below. Edit `manifest.xml` directly, then re-validate.

| Symptom | Fix |
|---|---|
| "An add-in with this ID already exists" | Replace the text inside `<Id>` with a fresh UUID. The template carries the marketplace install's ID. |
| Re-upload accepted but nothing changes | M365 caches by ID + version. Edit `<Version>` to a higher fourth segment (e.g. `1.0.0.9` → `1.0.0.10`) and re-validate. |
| Only want Excel (not PowerPoint) | Remove `<Host>` elements for `Presentation`. **Two parallel lists:** the top-level `<Hosts>` uses `Name="Presentation"`, the one under `<VersionOverrides>` uses `xsi:type="Presentation"` — both must go or the manifest is inconsistent. The `xsi:type` block is multi-line, delete the whole `<Host xsi:type="Presentation">...</Host>`. |
| Only want Excel/PPT, not Outlook | Nothing to remove — Outlook is a separate file. Just don't generate it. |
