---
description: Setup wizard — provision Vertex/Bedrock/Foundry/gateway, admin consent, generate manifest(s)
---

# Claude in Office — Direct Cloud Setup

You are walking an enterprise admin through configuring the Claude Office add-in
to call their own cloud instead of Anthropic's API. The output is a customized
`manifest.xml` they deploy via M365 Admin Center.

**Before anything else:** the setup log lives at
`~/Desktop/claude-for-msft-365-install-setup.md` (resolve `~` for their platform). If it
exists, read it first — you may be resuming a prior run and can skip completed
steps. Start a new `## Run — <timestamp>` section and append each command and
its captured output (IDs, URLs) as you go.

**Check for Node.js** — Steps 4 and 6 shell out to `node` and `npx`. Run
`node --version`. If it's missing, **ask before installing** — it's their
machine. If they say yes, `brew install node` (mac) / `winget install OpenJS.NodeJS`
(win) / whatever their package manager is. If no, stop here.

**When capturing values from the admin** (IDs, URLs, secrets pasted back from a
console) — don't use AskUserQuestion. That's a choice picker; they're holding a
string. Just say "paste the Client ID when you have it" and read it from their
next message. Use AskUserQuestion only for the actual branch points (gateway vs
vertex, per-user vs org-wide).

## Step 1 — How does the add-in reach Claude?

Ask this first, because it's the thing admins get wrong: **do you already run
an LLM gateway (LiteLLM, Portkey, Kong, etc.)?**

- **Yes → `gateway`.** Even if the gateway routes to Vertex or Bedrock under
  the hood — the add-in talks to *your gateway*, not to Google or AWS. You
  just need the gateway URL.
- **No → `vertex` or `bedrock`.** The add-in authenticates directly to the
  cloud provider. Pick where your infra lives.

| Path | What it means | Provisioning | Manifest keys |
|---|---|---|---|
| `gateway` | Add-in → your gateway → (whatever) | None | `gateway_url` (+ `gateway_api_format` if not `/v1/messages`) |
| `vertex` | Add-in → Google Vertex AI, directly | Google OAuth client | `gcp_project_id`, `gcp_region`, `google_client_id`, `google_client_secret` |
| `bedrock` | Add-in → AWS Bedrock, directly | IAM OIDC provider + role | `aws_role_arn`, `aws_region` |
| `foundry` | Add-in → Azure AI Foundry, directly | Foundry resource + API key | `azure_resource_name`, `azure_api_key` |
| `foundry` (keyless) | Add-in → Azure AI Foundry, per-user Entra sign-in | Foundry resource + your Entra app | `azure_resource_name`, `entra_sso=1`, `graph_client_id`, `entra_scope=https://cognitiveservices.azure.com/.default`, `gateway_auth_source=entra` |

Bedrock and per-user config (bootstrap endpoint or extension attrs) need
`entra_sso=1` — the add-in acquires the user's Entra ID token to authenticate
those flows. See the Entra SSO section in [manifest](manifest.md).

## Step 1b — Which Office apps?

Ask: **Excel/Word/PowerPoint, Outlook, or both?** Outlook is a separate
manifest and has extra prerequisites.

If they're deploying Outlook:
- **Outlook needs a newer model.** On a third-party platform, Claude for
  Outlook supports only Claude Opus 4.7 and later and Claude Sonnet 5 and
  later. Confirm one of those in Step 6: with only older models enabled, the
  add-in connects and then fails on every message.
- **Microsoft Graph admin consent is required.** Run
  [consent](consent.md#outlook--microsoft-graph-consent) — a Global Admin opens
  one URL and clicks Accept. Do this before generating the manifest so you can
  ask whether they're using Anthropic's app (no `graph_client_id` needed) or
  their own Entra app (capture `graph_client_id`).

Branch to the matching section below.

---

## Vertex AI

### 1a. Prerequisites

Confirm with the admin:
- GCP project ID (they should know this)
- Region with Claude model quota (typically `us-east5`)

### 1b. Create the OAuth client

No `gcloud` command exists for this. Open the console link (substitute their
project ID), walk them through, they paste back the client ID and secret.

> Open: `https://console.cloud.google.com/apis/credentials?project=<PROJECT_ID>`
> → **Create Credentials** → **OAuth client ID**
> - Application type: **Web application**
> - Name: `Claude for Office`
> - Authorized redirect URI: `https://pivot.claude.ai/auth/callback`
> → **Create** → copy the **Client ID** and **Client Secret**

Enable the Vertex API while they're there:

```bash
gcloud services enable aiplatform.googleapis.com --project=<PROJECT_ID>
```

Capture: `gcp_project_id`, `gcp_region`, `google_client_id`, `google_client_secret`.

Continue to [Step 3](#step-3--decide-whats-org-wide-vs-per-user). Vertex uses
Google OAuth, not Entra, so admin consent isn't needed unless you also opt into
per-user config (in which case come back to Step 2 after deciding in Step 3).

---

## Bedrock

### 1a. Prerequisites

Confirm with the admin:
- AWS account ID and a region with Claude model access (usually `us-east-1`)
- Their Azure tenant ID (from Entra admin center, or `az account show --query tenantId`)
- `aws` CLI configured against the target account

### 1b. Create OIDC provider + role

Three `aws iam` calls. The trust policy's `aud` condition is the security
boundary — only tokens Azure minted for the Claude add-in can assume this role.

If a manifest will carry their own Entra app (`graph_client_id`, captured in
"Step 1b — Which Office apps?"), the add-in signs in as that app, so the ID
token's `aud` is that app's client ID and AWS rejects it unless it is listed.
Set `CLAUDE_APP_ID` below to their app's ID instead; if one manifest uses their
app and the other Anthropic's, list both IDs (`--client-id-list "<id1>" "<id2>"`,
and `["<id1>", "<id2>"]` as the value of the trust policy's `aud` condition).

Substitute their tenant ID and region:

```bash
TENANT_ID="<their-azure-tenant-guid>"
CLAUDE_APP_ID="c2995f31-11e7-4882-b7a7-ef9def0a0266"
AWS_REGION="us-east-1"
ACCOUNT=$(aws sts get-caller-identity --query Account --output text)
ISSUER="login.microsoftonline.com/${TENANT_ID}/v2.0"

# OIDC identity provider. Thumbprint is required by the API; AWS validates
# major IdPs via its own trust store, but the param can't be omitted.
THUMBPRINT=$(openssl s_client -servername login.microsoftonline.com \
  -connect login.microsoftonline.com:443 </dev/null 2>/dev/null \
  | openssl x509 -fingerprint -sha1 -noout | cut -d= -f2 | tr -d ':')

aws iam create-open-id-connect-provider \
  --url "https://${ISSUER}" \
  --client-id-list "${CLAUDE_APP_ID}" \
  --thumbprint-list "${THUMBPRINT}"

PROVIDER_ARN="arn:aws:iam::${ACCOUNT}:oidc-provider/${ISSUER}"

# Role with trust policy gated on aud.
aws iam create-role --role-name ClaudeBedrockAccess \
  --assume-role-policy-document '{
    "Version": "2012-10-17",
    "Statement": [{
      "Effect": "Allow",
      "Principal": {"Federated": "'"${PROVIDER_ARN}"'"},
      "Action": "sts:AssumeRoleWithWebIdentity",
      "Condition": {
        "StringEquals": {"'"${ISSUER}"':aud": "'"${CLAUDE_APP_ID}"'"}
      }
    }]
  }'

# Bedrock invoke permissions.
aws iam put-role-policy --role-name ClaudeBedrockAccess \
  --policy-name BedrockInvoke \
  --policy-document '{
    "Version": "2012-10-17",
    "Statement": [{
      "Effect": "Allow",
      "Action": ["bedrock:InvokeModel", "bedrock:InvokeModelWithResponseStream"],
      "Resource": [
        "arn:aws:bedrock:*::foundation-model/anthropic.*",
        "arn:aws:bedrock:*:'"${ACCOUNT}"':inference-profile/us.anthropic.*"
      ]
    }]
  }'

echo "aws_role_arn: arn:aws:iam::${ACCOUNT}:role/ClaudeBedrockAccess"
```

If `create-open-id-connect-provider` errors with `EntityAlreadyExists`, a
provider for that issuer already exists — that's fine, the role will trust it;
add any client ID it lacks with `aws iam add-client-id-to-open-id-connect-provider`,
and if the role exists too, make sure its trust policy's `aud` condition lists
the ID (`aws iam update-assume-role-policy` replaces the whole trust policy, so
start from the current one:
`aws iam get-role --role-name ClaudeBedrockAccess --query Role.AssumeRolePolicyDocument`).
The ARN is deterministic (`arn:aws:iam::<account>:oidc-provider/<issuer>`).

Capture: `aws_role_arn`, `aws_region`. Add `entra_sso=1` when generating the
manifest — Bedrock needs the Entra ID token as the STS web identity.

Continue to [Step 2](#step-2--azure-admin-consent).

---

## Gateway

No provisioning. Ask for the gateway base URL (LiteLLM, Portkey, etc) and the
token. If the token varies per user, it goes in [Step 5](#step-5--per-user-config)
instead of the manifest.

Capture: `gateway_url`, `gateway_token`.

**API format.** Ask: does the gateway expose the Anthropic `/v1/messages` API,
or is it a pass-through to Bedrock (`/model/{id}/invoke…`) or Vertex
(`…:rawPredict`)? Almost always Anthropic — LiteLLM/Portkey/Kong default to
it, and a unified `/v1/messages` route is the point of running a gateway. Only
set `gateway_api_format` to `bedrock` or `vertex` if the gateway is a thin
proxy that preserves the upstream wire format. If `vertex`, also capture
`gcp_project_id` (their GCP project) and `gcp_region` (typically `us-east5`) —
they're path segments in the URL the add-in constructs. Point `gateway_url` at
the pass-through path, e.g. `https://litellm.acme.com/bedrock` or
`…/vertex_ai/v1`.

**Auth header scheme.** The add-in sends the token as `x-api-key: <token>` by
default — this is what LiteLLM, Portkey, and Kong accept out of the box. If
your gateway expects `Authorization: Bearer <token>` instead (common for
custom/enterprise gateways), set `gateway_auth_header=authorization`. If
you're unsure, run the Step 6 smoke test with `x-api-key`
first — a 401 with "no Authorization header" in your gateway logs means you
need `authorization`.

Continue to [Step 3](#step-3--decide-whats-org-wide-vs-per-user). Gateway auth
is token-based, not Entra, so admin consent isn't needed unless you also opt
into per-user config (in which case come back to Step 2 after deciding in Step 3).

---

## Azure AI Foundry

### 1a. Prerequisites

Confirm with the admin:
- An Azure AI Foundry resource with at least one Claude model deployed
- The resource name (the subdomain of the endpoint URL — e.g. `contoso-foundry`
  from `https://contoso-foundry.services.ai.azure.com`)

### 1b. Get the API key

Open the resource in the Azure Portal, then **Keys and Endpoint** → copy
**KEY 1**. The add-in auto-detects which Claude models are deployed in the
resource, so no model config is needed here.

Capture: `azure_resource_name`, `azure_api_key`.

### 1c. Keyless alternative: per-user Entra sign-in

To avoid distributing the resource key, skip it and have each user authenticate
with their own Entra identity. Instead of the API key, capture
`azure_resource_name`, `entra_sso=1`, `graph_client_id` (your own Entra app),
`entra_scope=https://cognitiveservices.azure.com/.default`, and
`gateway_auth_source=entra`. This needs the Entra app configured with the Azure
Cognitive Services `user_impersonation` permission and each user granted the
**Cognitive Services User** role on the resource — see [entra-app](entra-app.md).

Continue to [Step 3](#step-3--decide-whats-org-wide-vs-per-user). Key-based
Foundry auth needs no admin consent unless you also opt into per-user config;
the keyless Entra path always needs admin consent on the Cognitive Services
permission (Step 2).

---

## Step 2 — Azure admin consent

**Only required when `entra_sso=1`** — that is, Bedrock (the Entra token is the
STS web identity) or per-user config via extension attrs/bootstrap. If neither
applies, skip to Step 3.

Read `${CLAUDE_PLUGIN_ROOT}/commands/consent.md` and follow it.

## Step 3 — Decide what's org-wide vs. per-user

The add-in reads per-user extension attributes first, falls back to manifest
params. On Anthropic's Entra app (the default, when `graph_client_id` is unset),
extension attrs carry only the eight connection keys (gateway URL and token,
Bedrock role and region, GCP project and region, Google OAuth client ID and
secret — see `update-user-attrs.md`); anything else that varies per user needs
a bootstrap endpoint. So the question is: **of the values captured in Step 1, do
any vary per user?**

Ask concretely — don't make them map it themselves:
- Gateway: is it one URL for everyone? One token, or a token per user?
- Vertex: same project for everyone? Same region, or do some users need a
  different one for data residency?
- Bedrock: same role for everyone, or team-specific roles?

| Answer | Split |
|---|---|
| Nothing varies | Everything → manifest. Skip Step 5. |
| Unique per user (e.g. gateway token) | Unique key → Step 5, rest → manifest. |

Write the split into the setup log so Step 4 and Step 5 each know their subset.

## Step 4 — Generate the manifest

Read `${CLAUDE_PLUGIN_ROOT}/commands/manifest.md` and follow it with the
**org-wide** values from Step 3. Generate one file per host from Step 1b:

```bash
node "${CLAUDE_PLUGIN_ROOT}/scripts/build-manifest.mjs" office  manifest.xml         <key>=<value> ...
node "${CLAUDE_PLUGIN_ROOT}/scripts/build-manifest.mjs" outlook manifest-outlook.xml <key>=<value> ...
```

Then validate each:

```bash
npx -y office-addin-manifest validate manifest.xml
npx -y office-addin-manifest validate manifest-outlook.xml
```

## Step 5 — Per-user config

Skip unless Step 3 routed something here. Otherwise pick a mechanism by what
you're carrying:

| Carrying | Use | Read |
|---|---|---|
| One of the eight connection keys from Step 3 — token, region, role | Extension attrs | `${CLAUDE_PLUGIN_ROOT}/commands/update-user-attrs.md` |
| `mcp_servers`, `skills`, any other provider, telemetry or policy key, anything structured | Bootstrap endpoint | `${CLAUDE_PLUGIN_ROOT}/commands/bootstrap.md` |

Attrs are an `az rest PATCH` per user — less work, but on Anthropic's app only
those eight keys, and always flat strings ≤256 chars. Bootstrap is an HTTPS
service you build — more work, no shape limits.

## Step 6 — Verify a model is reachable

Before they deploy, confirm at least one of **Claude Sonnet 4.5** or
**Claude Opus 4.5** (or newer) actually answers — for Outlook, **Claude Opus
4.7** or **Claude Sonnet 5** (or newer), so run the checks below against one of
those rather than the Sonnet 4.5 in the examples (in the
`gateway_api_format=bedrock` curl, `us.anthropic.claude-opus-4-7` or
`us.anthropic.claude-sonnet-5`, with no `-v1:0` suffix; in the `vertex` one,
`claude-opus-4-7` or `claude-sonnet-5`, with no `@` date). A manifest that
points at an unenabled model deploys fine and then fails silently at first user
message.

**Gateway:** probe with a 1-token request. 200 means it works. 404 means the
gateway doesn't route that model name — try the other, or ask them to check
their gateway config. 429 means auth works but no quota on that model — try
the other. 401/403 means the token is wrong, which is a Step 1 problem.

Pick the curl that matches `gateway_api_format`. (Windows: swap `/dev/null`
for `NUL`. If `gateway_auth_header=x-api-key`, swap the auth header line for
`-H 'x-api-key: <token>'`.)

`gateway_api_format=anthropic` (default):
```bash
curl -s -o /dev/null -w '%{http_code}\n' "<gateway_url>/v1/messages" \
  -H 'content-type: application/json' -H 'authorization: Bearer <token>' \
  -d '{"model":"claude-sonnet-4-5","max_tokens":1,"messages":[{"role":"user","content":"hi"}]}'
```

`gateway_api_format=bedrock` — model goes in the path, **not** the body:
```bash
curl -s -o /dev/null -w '%{http_code}\n' \
  "<gateway_url>/model/us.anthropic.claude-sonnet-4-5-20250929-v1:0/invoke" \
  -H 'content-type: application/json' -H 'authorization: Bearer <token>' \
  -d '{"anthropic_version":"bedrock-2023-05-31","max_tokens":1,"messages":[{"role":"user","content":"hi"}]}'
```

`gateway_api_format=vertex` — model, project, and region all go in the path:
```bash
curl -s -o /dev/null -w '%{http_code}\n' \
  "<gateway_url>/projects/<gcp_project_id>/locations/<gcp_region>/publishers/anthropic/models/claude-sonnet-4-5@20250929:rawPredict" \
  -H 'content-type: application/json' -H 'authorization: Bearer <token>' \
  -d '{"anthropic_version":"vertex-2023-10-16","max_tokens":1,"messages":[{"role":"user","content":"hi"}]}'
```

**Vertex:** model enablement is click-ops — the EULA accept has no API. Open
the Model Garden page, confirm at least one model (for Outlook, Opus 4.7+ or
Sonnet 5+) shows **Enabled** (not "Request access") for their region:

> `https://console.cloud.google.com/vertex-ai/publishers/anthropic?project=<PROJECT_ID>`

If it says "Request access", they click through, accept terms, wait for
enable. No API call until they confirm.

**Bedrock:** AWS no longer has a per-model access page: serverless models are
enabled by default, but two one-time steps remain. Anthropic models need a
use-case form per account (submitting it from an AWS Organization's management
account covers its member accounts), and each model is subscribed through AWS
Marketplace the first time an identity with the `aws-marketplace:Subscribe`,
`ViewSubscriptions` and `Unsubscribe` permissions invokes it in the account.
The `ClaudeBedrockAccess` role has none of these, so users cannot trigger that
subscription; an admin who has them makes the first call. Signed in as that
admin, in the Bedrock console for their region, pick a Claude 4.5+ model (for
Outlook, Opus 4.7+ or Sonnet 5) from the model catalog, submit the use-case
details if the console asks for them, then open the model in the playground and
send a test prompt. AWS finishes the subscription in the background and a first
prompt can answer even if the subscription then fails (for example, if the
account has no valid payment method for AWS Marketplace), so send a second
prompt 15 minutes later and confirm it also gets a reply — once for each model
users should be able to pick:

> `https://console.aws.amazon.com/bedrock/home?region=<aws_region>`

Log the verified model name to the setup log. Don't proceed until you have a
200, a confirmed "Enabled", or a Bedrock test prompt that still answers 15
minutes after the first — whichever matches their path.

## Step 7 — Deploy

Walk them through the upload — there are a few screens, and the user-assignment
one is a real decision.

> Open: `https://admin.cloud.microsoft/?#/Settings/IntegratedApps`
> → **Upload custom apps**
> - App type: **Office Add-in**
> - Choose how: **Upload manifest file (.xml) from device** → select `manifest.xml`
> - It validates on upload. If it errors here, Step 4's `npx office-addin-manifest validate` should have caught it — re-run that.

**Users screen** — the decision point:
- If Step 5 was skipped (nothing varies per user) → **Entire organization** is fine.
- If Step 5 wrote per-user attrs → assign to **Specific users/groups** matching
  exactly who got PATCHed. Everyone else would open the add-in with no config.
- First deploy? Start with **Just me** or a pilot group, confirm it works, then
  widen. You can change assignment later without redeploying.

> → **Accept permissions** → **Finish deployment**

Propagation to users takes up to 24 hours (usually much faster). The add-in
appears under **Home → Add-ins** in Excel/Word/PowerPoint once it lands.

Append the final manifest path and the assignment scope to the setup log. Done.
